# Retrieval Augmented Generation with Contextual Embeddings

Learn how to improve RAG performance using contextual embeddings to add relevant context to each chunk before embedding.

## Contents

- `guide.ipynb`: Main tutorial notebook
- `data/`: Data files for examples and testing
- `evaluation/`: Evaluation scripts using Promptfoo

For evaluation instructions, see `evaluation/README.md`.
